# Thresholds and where they come from

Use these as the literature's conventions, not as laws. Quote the source when you apply one. Where no threshold is given, report the value and compare to your controls/reference proteins.

## Complex re-prediction (Part A1, A4)
| Quantity | Convention | Source |
|---|---|---|
| AF2 interface pAE ("pAE_interaction") | < 10 → sharply higher experimental success; used as the pass mark in RFdiffusion's in-silico success definition | Bennett et al., Nat Commun 2023 (PMC10163288): AF2 with target template + initial guess; "sharp increases in success rates for designs with pAE_interaction < 10"; retrospectively AF2 filtering would have raised success nearly 10-fold, and two prospective AF2-filtered libraries had 8- and 30-fold higher success than physics-filtered ones. The < 10 mark is calibrated for AF2 with initial guess; other predictors' PAE values have not been calibrated this way. Watson et al. (RFdiffusion), Nature 2023 (PMC10468394): in-silico success = monomer pLDDT > 80, interaction pAE < 10, monomer RMSD to design < 1 Å |
| ipSAE (interface-restricted pTM from the PAE matrix) | higher is better; across 3,766 lab-tested designs AF3 ipSAE_min gave 1.4× the average precision of ipAE; best combined with physics descriptors; performance varies by target | Dunbrack, bioRxiv 2025 (PMC11844409); Overath et al., bioRxiv 2025 10.1101/2025.08.14.670059 |
| ipTM / i_pTM | binary binder/non-binder predictor; "does not correlate with the interaction affinity"; BindCraft's own AF2 acceptance marks are pLDDT > 0.8, i_pTM > 0.5, i_pAE (normalised) < 0.35 — verify against its default_filters.json before quoting | Pacesa et al. (BindCraft), Nature 2025 (PMC12507698); the Adaptyv EGFR competition organisers' round-2 analysis found no significant correlation between any ranking metric (ipTM, iPAE, ESM2 pseudo-log-likelihood) and measured KD; competition write-up: Cotet et al., bioRxiv 10.1101/2025.04.17.648362 |
| DockQ (pose agreement between two models of the same complex) | ≥ 0.80 high, ≥ 0.49 medium, ≥ 0.23 acceptable (CAPRI classes) | Basu & Wallner, PLoS One 2016 (DockQ); DockQ v2 |
| Binder RMSD, predicted complex vs design | ≈ 1–2 Å is what solved de novo complexes achieve vs their design models | Predictor vs experiment: AF2 with target template + initial guess reproduced 5/5 previously solved minibinder complexes to ≈ 1–2 Å (Bennett 2023). Experiment vs design model: Gainza et al., Nature 2023 (two binder co-crystals, 0.8 and 2.0 Å backbone RMSD to design); Pacesa et al. 2025 (BindCraft BBF-14 complex, 1.7 Å); Cao et al., Nature 2022 (five solved complexes, 0.6–2.5 Å) |

## Monomer (Part A2, B6)
| Quantity | Convention | Source |
|---|---|---|
| Monomer pLDDT | > 80 | RFdiffusion in-silico criteria (Watson 2023) |
| Monomer RMSD to design | < 1 Å (RFdiffusion); bound-vs-unbound binder RMSD < 3.5 Å (BindCraft filter) | Watson 2023; Pacesa 2025 |
| Typical de novo miniprotein stability | Tm > 70 °C (many > 90 °C); trypsin-resistant; weeks at room temperature | Chevalier et al., Nature 2017 (PMC5802399); Cao et al., Science 2020 (PMC7857403); Rocklin et al., Science 2017 (>15,000 designs, protease-stability by display); Tsuboyama et al., Nature 2023 (776,298 stability measurements, domains 40–72 aa) |

## Interface physics (Part A11) — BindCraft's default filters, for orientation
Shape complementarity > 0.60; > 3 interface H-bonds; < 4 unsatisfied buried polar atoms at the interface; binder surface hydrophobicity < 35 % (values as reported in the paper's methods; check inequality inclusivity against BindCraft's default_filters.json before quoting as exact). Rosetta ddG "remains an effective filter" but discriminated worse than AF2 pAE (Bennett 2023). Source: Pacesa et al. 2025 methods; Bennett 2023.

## What the filters buy, and do not
- Adding AF2-type confidence filtering raised wet-lab success roughly an order of magnitude over physics-only filtering (Bennett 2023; Watson 2023 attributes one of RFdiffusion's two orders of magnitude to it).
- They are pass/fail enrichers, not affinity predictors (BindCraft; Adaptyv EGFR).
- Expression of modern de novo minibinders was high in the one large public test (Adaptyv EGFR round 2: 378/400 expressed after designers added an expression proxy; SolubleMPNN recommended as a final check — Adaptyv blog posts on the competition).
- No published evidence we know of that molecular dynamics improves hit rate beyond these filters; use it as a red-flag screen only.

## Developability references (Part B)
- Antibody developability flag sets, for orientation only (they are calibrated on clinical IgGs and do not transfer to other folds): Jain et al., PNAS 2017 114:944 (137 clinical-stage mAbs × 12 biophysical assays; approved mAbs carry fewest flags); Raybould et al., PNAS 2019 116:4025, Therapeutic Antibody Profiler (242 clinical-stage Fvs; five guidelines: total CDR length, CDR-vicinity surface-hydrophobicity patches, positive-charge patches, negative-charge patches, Fv charge symmetry).
- Spatial aggregation propensity (SAP) and the Developability Index: Chennamsetty et al., PNAS 2009; Lauer et al., J Pharm Sci 2012. Structure-based aggregation: Aggrescan3D 2.0 (Kuriata et al., NAR 2019; standalone Bioinformatics 2019). Sequence-based: CamSol (Sormanni et al., J Mol Biol 2015), Protein-Sol (Hebditch et al., Bioinformatics 2017), NetSolP (Thumuluri et al., Bioinformatics 2022). β-aggregation: TANGO (Fernandez-Escamilla et al., Nat Biotechnol 2004), AGGRESCAN (Conchillo-Solé et al., BMC Bioinformatics 2007: hot spot = ≥ 5 consecutive residues with windowed propensity above threshold and no proline; window 5 for ≤ 75 residues, 7 for ≤ 175).
- Chemical-liability motif ranking (antibody forced-degradation data): Lu et al., mAbs 2019 (131 antibodies carrying clinical-stage variable regions, forced-degradation at low and high pH); Sydow et al., PLoS One 2014. Asn-Gly is by far the most labile deamidation motif; Asp-Gly the most labile isomerisation motif; rates depend on local flexibility and exposure.
- Immunogenicity risk assessment consensus: Jawa et al., Front Immunol 2020 (consensus that the root cause of anti-drug antibodies is a T-cell-dependent response whatever the driver — aggregates, host-cell proteins, impurities, immune modulation from target engagement, or the sequence of the drug itself); HLA-II predictors: NetMHCIIpan 4.x (DTU; academic licence), IEDB tools.
- PK by size: proteins well below albumin (67 kDa; glomerular sieving coefficient ≪ 0.01) are renally filtered; practical cut-off ≈ 30–50 kDa; unmodified small proteins clear in minutes–hours (examples: ecallantide 7 kDa t½ 2.0 h; anakinra 17 kDa 4–6 h). Size-parameterised two-pore PBPK predicts plasma PK across protein sizes a priori (Li & Shah, J Pharmacokinet Pharmacodyn 2019, PMC6531344). Subcutaneous bioavailability of proteins is variable (often 50–95 %). There is no validated sequence→PK model for non-antibody proteins; half-life is set by format (Fc fusion, albumin binding, PEG/PAS/XTEN).
